# Discovery
Source: https://modelcontextprotocol.io/specification/2026-07-28/server/discover

`server/discover` lets a client query a server's supported protocol versions,
capabilities, and identity before sending any other requests. Servers **MUST**
implement it.

## Request

The request carries no body parameters beyond the standard `_meta`:

```json theme={null}
{
  "jsonrpc": "2.0",
  "id": "discover-1",
  "method": "server/discover",
  "params": {
    "_meta": {
      "io.modelcontextprotocol/protocolVersion": "2026-07-28",
      "io.modelcontextprotocol/clientInfo": {
        "name": "ExampleClient",
        "version": "1.0.0"
      },
      "io.modelcontextprotocol/clientCapabilities": {}
    }
  }
}
```

## Response

The server replies with its supported protocol versions, capabilities, and
identity. This operation supports [caching](/specification/2026-07-28/server/utilities/caching).

```json theme={null}
{
  "jsonrpc": "2.0",
  "id": "discover-1",
  "result": {
    "resultType": "complete",
    "supportedVersions": ["2026-07-28"],
    "capabilities": {
      "tools": {},
      "resources": {}
    },
    "_meta": {
      "io.modelcontextprotocol/serverInfo": {
        "name": "ExampleServer",
        "version": "1.0.0"
      }
    },
    "instructions": "This server provides weather and resource utilities.",
    "ttlMs": 3600000,
    "cacheScope": "public"
  }
}
```

## When to Call

Calling `server/discover` is optional for clients — a client may invoke any
RPC inline and handle
[`UnsupportedProtocolVersionError`](/specification/2026-07-28/schema#unsupportedprotocolversionerror)
if the server does not support the requested version. However, `server/discover`
is useful in two scenarios:

* **Presenting server information.** While a client doesn't need to call
  `server/discover` to use the server, it's a convenient way to retrieve the
  server's identity, capabilities, and supported versions in a single request.
  For example, a client can present the capabilities a server supports from a
  single `server/discover` response instead of probing with separate
  `tools/list`, `prompts/list`, and `resources/list` requests.
* **stdio backward-compatibility probe.** On stdio, there is no per-request
  HTTP status code to drive fallback. A client that supports both modern
  (per-request `_meta`) and legacy (`initialize` handshake) servers **SHOULD**
  send `server/discover` first; see
  [stdio: Backward Compatibility](/specification/2026-07-28/basic/transports/stdio#backward-compatibility)
  for the fallback rules.

See [Protocol Version Negotiation](/specification/2026-07-28/basic/versioning#protocol-version-negotiation)
for the full version-selection flow. For HTTP-specific status codes returned for
unknown methods, see the [Protocol Version Header](/specification/2026-07-28/basic/transports/streamable-http#protocol-version-header)
section in Transports.

## Data Types

### DiscoverResult

A discovery result includes:

* `supportedVersions`: Protocol versions the server supports. The client should
  choose one of these for subsequent requests.
* `capabilities`: Capabilities the server supports (tools, resources, prompts,
  etc.)
* `_meta['io.modelcontextprotocol/serverInfo']`: Name and version of the server
  software. Servers **SHOULD** include this field.
* `instructions`: Optional natural-language guidance for LLMs on how to use
  this server effectively

> [!NOTE]
>
> `serverInfo` is self-reported by the server and is not verified by the
> protocol. It is intended for display, logging, and debugging. Clients **SHOULD
> NOT** use it to change their behavior, and **SHOULD NOT** rely on it for
> security decisions.