# Overview
Source: https://modelcontextprotocol.io/specification/2026-07-28/server/index

Servers provide the fundamental building blocks for adding context to language models via
MCP. These primitives enable rich interactions between clients, servers, and language
models:

* **Prompts**: Pre-defined templates or instructions that guide language model
  interactions
* **Resources**: Structured data or content that provides additional context to the model
* **Tools**: Executable functions that allow models to perform actions or retrieve
  information

Each primitive can be summarized in the following control hierarchy:

| Primitive | Control | Description | Example |
| - | - | - | - |
| Prompts | User-controlled | Interactive templates invoked by user choice | Slash commands, menu options |
| Resources | Application-controlled | Contextual data attached and managed by the client | File contents, git history |
| Tools | Model-controlled | Functions exposed to the LLM to take actions | API POST requests, file writing |

Explore these key primitives in more detail below:

> [card] [Prompts](/specification/2026-07-28/server/prompts)

> [card] [Resources](/specification/2026-07-28/server/resources)

> [card] [Tools](/specification/2026-07-28/server/tools)