# Prompts
Source: https://modelcontextprotocol.io/specification/2026-07-28/server/prompts

The Model Context Protocol (MCP) provides a standardized way for servers to expose prompt
templates to clients. Prompts allow servers to provide structured messages and
instructions for interacting with language models. Clients can discover available
prompts, retrieve their contents, and provide arguments to customize them.

> [!NOTE]
>
> For brevity, the request examples on this page omit the `_meta` request
> metadata (`io.modelcontextprotocol/protocolVersion`,
> `io.modelcontextprotocol/clientInfo`, and
> `io.modelcontextprotocol/clientCapabilities`). Every request **MUST** include
> the required `_meta` fields; see
> [`_meta`](/specification/2026-07-28/basic/index#_meta).

## User Interaction Model

Prompts are designed to be **user-controlled**, meaning they are exposed from servers to
clients with the intention of the user being able to explicitly select them for use.
This refers to who decides when the prompt is used, not who authors its content. Prompt
content is defined by the server.

Typically, prompts would be triggered through user-initiated commands in the user
interface, which allows users to naturally discover and invoke available prompts.

For example, as slash commands:

![Example of prompt exposed as slash command](https://mintcdn.com/mcp/UAHvrCg8SwnAZwI3/specification/2026-07-28/server/slash-command.png?fit=max\&auto=format\&n=UAHvrCg8SwnAZwI3\&q=85\&s=7ed7762fc5e3b4b32cba2a71ede48000)

However, implementors are free to expose prompts through any interface pattern that suits
their needs—the protocol itself does not mandate any specific user interaction
model.

## Capabilities

Servers that support prompts **MUST** declare the `prompts` capability in their
[`DiscoverResult`](/specification/2026-07-28/schema#discoverresult):

```json theme={null}
{
  "capabilities": {
    "prompts": {
      "listChanged": true
    }
  }
}
```

`listChanged` indicates whether the server will emit notifications when the list of
available prompts changes.

Servers that declare the `prompts` capability **MUST** respond to `prompts/list` requests
with the set of prompts currently available to the requesting client. This set **MAY** be
empty and **MAY** change over time (see
[List Changed Notification](#list-changed-notification)), but **MUST NOT** vary
per-connection or as a side effect of other requests on the connection. The set
**MAY** vary by the authorization presented on the request — for example, returning
only the prompts the caller's granted scopes permit — since credentials are
per-request input, not connection state.

## Protocol Messages

### Listing Prompts

To retrieve available prompts, clients send a `prompts/list` request. This operation
supports [pagination](/specification/2026-07-28/server/utilities/pagination) and [caching](/specification/2026-07-28/server/utilities/caching).

**Request:**

```json theme={null}
{
  "jsonrpc": "2.0",
  "id": 1,
  "method": "prompts/list",
  "params": {
    "cursor": "optional-cursor-value"
  }
}
```

**Response:**

```json theme={null}
{
  "jsonrpc": "2.0",
  "id": 1,
  "result": {
    "resultType": "complete",
    "prompts": [
      {
        "name": "code_review",
        "title": "Request Code Review",
        "description": "Asks the LLM to analyze code quality and suggest improvements",
        "arguments": [
          {
            "name": "code",
            "description": "The code to review",
            "required": true
          }
        ],
        "icons": [
          {
            "src": "https://example.com/review-icon.svg",
            "mimeType": "image/svg+xml",
            "sizes": ["any"]
          }
        ]
      }
    ],
    "nextCursor": "next-page-cursor",
    "ttlMs": 600000,
    "cacheScope": "public"
  }
}
```

### Getting a Prompt

To retrieve a specific prompt, clients send a `prompts/get` request. Arguments may be
auto-completed through [the completion API](/specification/2026-07-28/server/utilities/completion).

**Request:**

```json theme={null}
{
  "jsonrpc": "2.0",
  "id": 2,
  "method": "prompts/get",
  "params": {
    "name": "code_review",
    "arguments": {
      "code": "def hello():\n    print('world')"
    }
  }
}
```

**Response:**

```json theme={null}
{
  "jsonrpc": "2.0",
  "id": 2,
  "result": {
    "resultType": "complete",
    "description": "Code review prompt",
    "messages": [
      {
        "role": "user",
        "content": {
          "type": "text",
          "text": "Please review this Python code:\ndef hello():\n    print('world')"
        }
      }
    ]
  }
}
```

Servers **MAY** also respond to `prompts/get` with an [`InputRequiredResult`](/specification/2026-07-28/basic/patterns/mrtr#inputrequiredresult) to indicate that additional input is needed before the prompt can be resolved. This follows the [multi round-trip requests](/specification/2026-07-28/basic/patterns/mrtr#multi-round-trip-requests) mechanism. When retrying the request, clients include `inputResponses` and, if provided by the server, `requestState` in the request parameters.

### List Changed Notification

When the list of available prompts changes, servers that declared the `listChanged`
capability **SHOULD** send a notification to clients that have opened a
[`subscriptions/listen`](/specification/2026-07-28/basic/patterns/subscriptions) stream with
`promptsListChanged: true`:

```json theme={null}
{
  "jsonrpc": "2.0",
  "method": "notifications/prompts/list_changed",
  "params": {
    "_meta": {
      "io.modelcontextprotocol/subscriptionId": "listen-1"
    }
  }
}
```

## Message Flow

```mermaid theme={null}
sequenceDiagram
    participant Client
    participant Server

    Note over Client,Server: Discovery
    Client->>Server: prompts/list
    Server-->>Client: List of prompts

    Note over Client,Server: Usage
    Client->>Server: prompts/get
    Server-->>Client: Prompt content

    opt listChanged
      Client->>Server: subscriptions/listen (promptsListChanged: true)
      Server--)Client: notifications/subscriptions/acknowledged
      Note over Client,Server: Changes
      Server--)Client: notifications/prompts/list_changed
      Client->>Server: prompts/list
      Server-->>Client: Updated prompts
    end
```

## Data Types

### Prompt

A prompt definition includes:

* `name`: Unique identifier for the prompt
* `title`: Optional human-readable name of the prompt for display purposes.
* `description`: Optional human-readable description
* `icons`: Optional array of icons for display in user interfaces
* `arguments`: Optional list of arguments for customization

### PromptMessage

Messages in a prompt can contain:

* `role`: Either "user" or "assistant" to indicate the speaker
* `content`: One of the following content types:

> [!NOTE]
>
> All content types in prompt messages support optional
> [annotations](/specification/2026-07-28/server/resources#annotations) for
> metadata about audience, priority, and modification times.

#### Text Content

Text content represents plain text messages:

```json theme={null}
{
  "type": "text",
  "text": "The text content of the message"
}
```

This is the most common content type used for natural language interactions.

#### Image Content

Image content allows including visual information in messages:

```json theme={null}
{
  "type": "image",
  "data": "base64-encoded-image-data",
  "mimeType": "image/png"
}
```

The image data **MUST** be base64-encoded and include a valid MIME type. This enables
multi-modal interactions where visual context is important.

#### Audio Content

Audio content allows including audio information in messages:

```json theme={null}
{
  "type": "audio",
  "data": "base64-encoded-audio-data",
  "mimeType": "audio/wav"
}
```

The audio data MUST be base64-encoded and include a valid MIME type. This enables
multi-modal interactions where audio context is important.

#### Resource Links

Prompt messages **MAY** include links to
[Resources](/specification/2026-07-28/server/resources), to provide additional context or
data without embedding the resource contents directly. In this case, the prompt message
returns a URI that can be fetched by the client:

```json theme={null}
{
  "type": "resource_link",
  "uri": "file:///project/src/main.rs",
  "name": "main.rs",
  "description": "Primary application entry point",
  "mimeType": "text/x-rust"
}
```

Resource links support the same [Resource annotations](/specification/2026-07-28/server/resources#annotations)
as regular resources to help clients understand how to use them.

#### Embedded Resources

Embedded resources allow referencing server-side resources directly in messages:

```json theme={null}
{
  "type": "resource",
  "resource": {
    "uri": "resource://example",
    "mimeType": "text/plain",
    "text": "Resource content"
  }
}
```

Resources can contain either text or binary (blob) data and **MUST** include:

* A valid resource URI
* The appropriate MIME type
* Either text content or base64-encoded blob data

Embedded resources enable prompts to seamlessly incorporate server-managed content like
documentation, code samples, or other reference materials directly into the conversation
flow.

## Error Handling

Servers **SHOULD** return standard JSON-RPC errors for common failure cases:

* Invalid prompt name: `-32602` (Invalid params)
* Missing required arguments: `-32602` (Invalid params)
* Internal errors: `-32603` (Internal error)

## Implementation Considerations

1. Servers **SHOULD** validate prompt arguments before processing
2. Clients **SHOULD** handle pagination for large prompt lists
3. Both parties **SHOULD** respect capability negotiation

## Security

Implementations **MUST** carefully validate all prompt inputs and outputs to prevent
injection attacks or unauthorized access to resources.