# Resources
Source: https://modelcontextprotocol.io/specification/2026-07-28/server/resources

The Model Context Protocol (MCP) provides a standardized way for servers to expose
resources to clients. Resources allow servers to share data that provides context to
language models, such as files, database schemas, or application-specific information.
Each resource is uniquely identified by a
[URI](https://datatracker.ietf.org/doc/html/rfc3986).

> [!NOTE]
>
> For brevity, the request examples on this page omit the `_meta` request
> metadata (`io.modelcontextprotocol/protocolVersion`,
> `io.modelcontextprotocol/clientInfo`, and
> `io.modelcontextprotocol/clientCapabilities`). Every request **MUST** include
> the required `_meta` fields; see
> [`_meta`](/specification/2026-07-28/basic/index#_meta).

## User Interaction Model

Resources in MCP are designed to be **application-driven**, with host applications
determining how to incorporate context based on their needs.

For example, applications could:

* Expose resources through UI elements for explicit selection, in a tree or list view
* Allow the user to search through and filter available resources
* Implement automatic context inclusion, based on heuristics or the AI model's selection

![Example of resource context picker](https://mintcdn.com/mcp/UAHvrCg8SwnAZwI3/specification/2026-07-28/server/resource-picker.png?fit=max\&auto=format\&n=UAHvrCg8SwnAZwI3\&q=85\&s=e2aa63c0e97d97eff5da87bdd3c2260e)

However, implementations are free to expose resources through any interface pattern that
suits their needs—the protocol itself does not mandate any specific user
interaction model.

## Capabilities

Servers that support resources **MUST** declare the `resources` capability:

```json theme={null}
{
  "capabilities": {
    "resources": {
      "listChanged": true,
      "subscribe": true
    }
  }
}
```

The capability supports two optional features:

* `listChanged`: whether the server will emit notifications when the list of available
  resources changes.
* `subscribe`: whether the server supports resource-specific update notifications
  for resources requested through `subscriptions/listen` using the
  `resourceSubscriptions` filter.

Servers may advertise either feature independently, together or neither.

Servers that support neither `listChanged` nor `subscribe` may omit both fields:

```json theme={null}
{
  "capabilities": {
    "resources": {}
  }
}
```

Servers that declare the `resources` capability **MUST** respond to `resources/list`
requests with the set of resources currently available to the requesting client. This set
**MAY** be empty and **MAY** change over time (see
[List Changed Notification](#list-changed-notification)), but **MUST NOT** vary
per-connection or as a side effect of other requests on the connection. The set
**MAY** vary by the authorization presented on the request — for example, returning
only the resources the caller's granted scopes permit — since credentials are
per-request input, not connection state.

## Protocol Messages

### Listing Resources

To discover available resources, clients send a `resources/list` request. This operation
supports [pagination](/specification/2026-07-28/server/utilities/pagination) and [caching](/specification/2026-07-28/server/utilities/caching).

**Request:**

```json theme={null}
{
  "jsonrpc": "2.0",
  "id": 1,
  "method": "resources/list",
  "params": {
    "cursor": "optional-cursor-value"
  }
}
```

**Response:**

```json theme={null}
{
  "jsonrpc": "2.0",
  "id": 1,
  "result": {
    "resultType": "complete",
    "resources": [
      {
        "uri": "file:///project/src/main.rs",
        "name": "main.rs",
        "title": "Rust Software Application Main File",
        "description": "Primary application entry point",
        "mimeType": "text/x-rust",
        "icons": [
          {
            "src": "https://example.com/rust-file-icon.png",
            "mimeType": "image/png",
            "sizes": ["48x48"]
          }
        ]
      }
    ],
    "nextCursor": "next-page-cursor",
    "ttlMs": 300000,
    "cacheScope": "public"
  }
}
```

### Reading Resources

To retrieve resource contents, clients send a `resources/read` request. This operation
supports [caching](/specification/2026-07-28/server/utilities/caching).

**Request:**

```json theme={null}
{
  "jsonrpc": "2.0",
  "id": 2,
  "method": "resources/read",
  "params": {
    "uri": "file:///project/src/main.rs"
  }
}
```

**Response:**

```json theme={null}
{
  "jsonrpc": "2.0",
  "id": 2,
  "result": {
    "resultType": "complete",
    "contents": [
      {
        "uri": "file:///project/src/main.rs",
        "mimeType": "text/x-rust",
        "text": "fn main() {\n    println!(\"Hello world!\");\n}"
      }
    ],
    "ttlMs": 60000,
    "cacheScope": "private"
  }
}
```

Servers **MAY** return multiple resource contents in response to a single
`resources/read` request. For example, a server could return the contents of
several files when a directory resource is read.

Servers **MAY** also respond to `resources/read` with an [`InputRequiredResult`](/specification/2026-07-28/basic/patterns/mrtr#inputrequiredresult) to indicate that additional input is needed before the resource can be read. This follows the [multi round-trip requests](/specification/2026-07-28/basic/patterns/mrtr#multi-round-trip-requests) mechanism. When retrying the request, clients include `inputResponses` and, if provided by the server, `requestState` in the request parameters.

Alternatively, if the scheme of `uri` is `https://`, clients may fetch the resource directly from the web. See the [Common URI Schemes section](#https//) for more information.

### Resource Templates

Resource templates allow servers to expose parameterized resources using
[URI templates](https://datatracker.ietf.org/doc/html/rfc6570). Arguments may be
auto-completed through [the completion API](/specification/2026-07-28/server/utilities/completion).
This operation supports [pagination](/specification/2026-07-28/server/utilities/pagination) and [caching](/specification/2026-07-28/server/utilities/caching).

**Request:**

```json theme={null}
{
  "jsonrpc": "2.0",
  "id": 3,
  "method": "resources/templates/list",
  "params": {
    "cursor": "optional-cursor-value"
  }
}
```

**Response:**

```json theme={null}
{
  "jsonrpc": "2.0",
  "id": 3,
  "result": {
    "resultType": "complete",
    "resourceTemplates": [
      {
        "uriTemplate": "file:///{path}",
        "name": "Project Files",
        "title": "📁 Project Files",
        "description": "Access files in the project directory",
        "mimeType": "application/octet-stream",
        "icons": [
          {
            "src": "https://example.com/folder-icon.png",
            "mimeType": "image/png",
            "sizes": ["48x48"]
          }
        ]
      }
    ],
    "nextCursor": "next-page-cursor",
    "ttlMs": 300000,
    "cacheScope": "public"
  }
}
```

### List Changed Notification

When the list of available resources changes, servers that declared the `listChanged`
capability **SHOULD** send a notification to clients that have opened a
[`subscriptions/listen`][subscriptions] stream with `resourcesListChanged: true`:

```json theme={null}
{
  "jsonrpc": "2.0",
  "method": "notifications/resources/list_changed",
  "params": {
    "_meta": {
      "io.modelcontextprotocol/subscriptionId": "listen-1"
    }
  }
}
```

### Subscriptions

Clients subscribe to change notifications for specific resources by sending a
[`subscriptions/listen`][subscriptions-listen] request with the resource URIs listed in
`notifications.resourceSubscriptions`. The server delivers
`notifications/resources/updated` on the resulting stream whenever a watched resource
changes.

```json theme={null}
{
  "jsonrpc": "2.0",
  "method": "notifications/resources/updated",
  "params": {
    "_meta": { "io.modelcontextprotocol/subscriptionId": 4 },
    "uri": "file:///project/src/main.rs"
  }
}
```

See [Subscriptions][subscriptions] for the full protocol mechanics (acknowledgment,
`subscriptionId` correlation, and cancellation).

[subscriptions-listen]: /specification/2026-07-28/schema#subscriptionslistenrequest

[subscriptions]: /specification/2026-07-28/basic/patterns/subscriptions

## Message Flow

```mermaid theme={null}
sequenceDiagram
    participant Client
    participant Server

    Note over Client,Server: Resource Discovery
    Client->>Server: resources/list
    Server-->>Client: List of resources

    Note over Client,Server: Resource Template Discovery
    Client->>Server: resources/templates/list
    Server-->>Client: List of resource templates

    Note over Client,Server: Resource Access
    Client->>Server: resources/read
    Server-->>Client: Resource contents

    Note over Client,Server: Subscribe to changes
    Client->>Server: subscriptions/listen (resourceSubscriptions)
    Server--)Client: notifications/subscriptions/acknowledged

    Note over Client,Server: Resource updated
    Server--)Client: notifications/resources/updated
    Client->>Server: resources/read
    Server-->>Client: Updated contents
```

## Data Types

### Resource

A resource definition includes:

* `uri`: Unique identifier for the resource
* `name`: The name of the resource.
* `title`: Optional human-readable name of the resource for display purposes.
* `description`: Optional description
* `icons`: Optional array of icons for display in user interfaces
* `mimeType`: Optional MIME type
* `annotations`: Optional [annotations](#annotations)
* `size`: Optional size in bytes

### Resource Template

A resource template definition includes:

* `uriTemplate`: [URI template](https://datatracker.ietf.org/doc/html/rfc6570) for constructing resource URIs
* `name`: The name of the resource template.
* `title`: Optional human-readable name of the resource template for display purposes.
* `description`: Optional description
* `icons`: Optional array of icons for display in user interfaces
* `mimeType`: Optional MIME type, only included if all resources that match the template have the same type
* `annotations`: Optional [annotations](#annotations)

### Resource Contents

Resources can contain either text or binary data:

#### Text Content

```json theme={null}
{
  "uri": "file:///example.txt",
  "mimeType": "text/plain",
  "text": "Resource content"
}
```

#### Binary Content

```json theme={null}
{
  "uri": "file:///example.png",
  "mimeType": "image/png",
  "blob": "base64-encoded-data"
}
```

### Annotations

Resources, resource templates and content blocks support optional annotations that provide hints to clients about how to use or display the resource:

* **`audience`**: An array indicating the intended audience(s) for this resource. Valid values are `"user"` and `"assistant"`. For example, `["user", "assistant"]` indicates content useful for both.
* **`priority`**: A number from 0.0 to 1.0 indicating the importance of this resource. A value of 1 means "most important" (effectively required), while 0 means "least important" (entirely optional).
* **`lastModified`**: An ISO 8601 formatted timestamp indicating when the resource was last modified (e.g., `"2025-01-12T15:00:58Z"`).

Example resource with annotations:

```json theme={null}
{
  "uri": "file:///project/README.md",
  "name": "README.md",
  "title": "Project Documentation",
  "mimeType": "text/markdown",
  "annotations": {
    "audience": ["user"],
    "priority": 0.8,
    "lastModified": "2025-01-12T15:00:58Z"
  }
}
```

Clients can use these annotations to:

* Filter resources based on their intended audience
* Prioritize which resources to include in context
* Display modification times or sort by recency

## Common URI Schemes

The protocol defines several standard URI schemes. This list is not
exhaustive—implementations are always free to use additional, custom URI schemes.

### https\://

Used to represent a resource available on the web.

Servers **SHOULD** use this scheme only when the client is able to fetch and load the
resource directly from the web on its own—that is, it doesn’t need to read the resource
via the MCP server.

For other use cases, servers **SHOULD** prefer to use another URI scheme, or define a
custom one, even if the server will itself be downloading resource contents over the
internet.

### file://

Used to identify resources that behave like a filesystem. However, the resources do not
need to map to an actual physical filesystem.

MCP servers **MAY** identify file:// resources with an
[XDG MIME type](https://specifications.freedesktop.org/shared-mime-info-spec/0.14/ar01s02.html#id-1.3.14),
like `inode/directory`, to represent non-regular files (such as directories) that don’t
otherwise have a standard MIME type.

### git://

Git version control integration.

### Custom URI Schemes

Custom URI schemes **MUST** be in accordance with [RFC3986](https://datatracker.ietf.org/doc/html/rfc3986),
taking the above guidance into account.

## Error Handling

If the requested resource does not exist, servers **MUST** return a JSON-RPC error with
code `-32602` (Invalid Params). Servers **SHOULD** return `-32603` for internal errors.

For backwards compatibility, clients **SHOULD** also accept `-32002` as a
resource not found error, as earlier protocol versions used this code.

Servers **MUST NOT** return an empty `contents` array for a non-existent resource. An empty array is ambiguous—it could mean the resource exists but has no content, or that it doesn't exist at all.

Example error:

```json theme={null}
{
  "jsonrpc": "2.0",
  "id": 5,
  "error": {
    "code": -32602,
    "message": "Resource not found",
    "data": {
      "uri": "file:///nonexistent.txt"
    }
  }
}
```

## Security Considerations

1. Servers **MUST** validate all resource URIs
2. Access controls **SHOULD** be implemented for sensitive resources
3. Binary data **MUST** be properly encoded
4. Resource permissions **SHOULD** be checked before operations
5. Servers **MUST** sanitize file paths to prevent directory traversal attacks
   when serving `file://` resources