# Tools
Source: https://modelcontextprotocol.io/specification/2026-07-28/server/tools

The Model Context Protocol (MCP) allows servers to expose tools that can be invoked by
language models. Tools enable models to interact with external systems, such as querying
databases, calling APIs, or performing computations. Each tool is uniquely identified by
a name and includes metadata describing its schema.

> [!NOTE]
>
> For brevity, the request examples on this page omit the `_meta` request
> metadata (`io.modelcontextprotocol/protocolVersion`,
> `io.modelcontextprotocol/clientInfo`, and
> `io.modelcontextprotocol/clientCapabilities`). Every request **MUST** include
> the required `_meta` fields; see
> [`_meta`](/specification/2026-07-28/basic/index#_meta).

## User Interaction Model

Tools in MCP are designed to be **model-controlled**, meaning that the language model can
discover and invoke tools automatically based on its contextual understanding and the
user's prompts.

However, implementations are free to expose tools through any interface pattern that
suits their needs—the protocol itself does not mandate any specific user
interaction model.

> [!WARNING]
>
> For trust & safety and security, there **SHOULD** always
> be a human in the loop with the ability to deny tool invocations.
>
> Applications **SHOULD**:
>
> * Provide UI that makes clear which tools are being exposed to the AI model
> * Insert clear visual indicators when tools are invoked
> * Present confirmation prompts to the user for operations, to ensure a human is in the
>   loop

## Capabilities

Servers that support tools **MUST** declare the `tools` capability:

```json theme={null}
{
  "capabilities": {
    "tools": {
      "listChanged": true
    }
  }
}
```

`listChanged` indicates whether the server will emit notifications when the list of
available tools changes.

Servers that declare the `tools` capability **MUST** respond to `tools/list` requests
with the set of tools currently available to the requesting client. This set **MAY** be
empty and **MAY** change over time (see
[List Changed Notification](#list-changed-notification)), but **MUST NOT** vary
per-connection or as a side effect of other requests on the connection. The set
**MAY** vary by the authorization presented on the request — for example, returning
only the tools the caller's granted scopes permit — since credentials are
per-request input, not connection state.

Servers **SHOULD** return tools in a deterministic order (i.e., the same ordering across
requests when the underlying set of tools has not changed). Deterministic ordering enables
clients to reliably cache the tool list and improves LLM prompt cache hit rates when tools
are included in model context.

## Protocol Messages

### Listing Tools

To discover available tools, clients send a `tools/list` request. This operation supports
[pagination](/specification/2026-07-28/server/utilities/pagination) and [caching](/specification/2026-07-28/server/utilities/caching).

**Request:**

```json theme={null}
{
  "jsonrpc": "2.0",
  "id": 1,
  "method": "tools/list",
  "params": {
    "cursor": "optional-cursor-value"
  }
}
```

**Response:**

```json theme={null}
{
  "jsonrpc": "2.0",
  "id": 1,
  "result": {
    "resultType": "complete",
    "tools": [
      {
        "name": "get_weather",
        "title": "Weather Information Provider",
        "description": "Get current weather information for a location",
        "inputSchema": {
          "type": "object",
          "properties": {
            "location": {
              "type": "string",
              "description": "City name or zip code"
            }
          },
          "required": ["location"]
        },
        "icons": [
          {
            "src": "https://example.com/weather-icon.png",
            "mimeType": "image/png",
            "sizes": ["48x48"]
          }
        ]
      }
    ],
    "nextCursor": "next-page-cursor",
    "ttlMs": 300000,
    "cacheScope": "public"
  }
}
```

### Calling Tools

To invoke a tool, clients send a `tools/call` request:

**Request:**

```json theme={null}
{
  "jsonrpc": "2.0",
  "id": 2,
  "method": "tools/call",
  "params": {
    "name": "get_weather",
    "arguments": {
      "location": "New York"
    }
  }
}
```

**Response:**

```json theme={null}
{
  "jsonrpc": "2.0",
  "id": 2,
  "result": {
    "resultType": "complete",
    "content": [
      {
        "type": "text",
        "text": "Current weather in New York:\nTemperature: 72°F\nConditions: Partly cloudy"
      }
    ],
    "isError": false
  }
}
```

If the response to a `tools/call` request is lost, the tool may already have run, and calling it again can repeat its effects. For tools from trusted servers, the `readOnlyHint` and `idempotentHint` [annotations](/specification/2026-07-28/schema#toolannotations) can help clients decide whether a retry is safe.

### Input Required Tool Results

Servers **MAY** respond to `tools/call` with an [`InputRequiredResult`](/specification/2026-07-28/basic/patterns/mrtr#inputrequiredresult) to indicate that additional input is needed before the tool call can be completed. This follows the [multi round-trip requests](/specification/2026-07-28/basic/patterns/mrtr#multi-round-trip-requests) mechanism.

When retrying the request with input responses, clients include `inputResponses` and, if provided by the server, `requestState` in the request parameters:

**Input Required Response:**

```json theme={null}
{
  "jsonrpc": "2.0",
  "id": 2,
  "result": {
    "resultType": "input_required",
    "inputRequests": {
      "github_login": {
        "method": "elicitation/create",
        "params": {
          "mode": "form",
          "message": "Please provide your GitHub username",
          "requestedSchema": {
            "type": "object",
            "properties": {
              "name": { "type": "string" }
            },
            "required": ["name"]
          }
        }
      }
    },
    "requestState": "eyJsb2NhdGlvbiI6Ik5ldyBZb3JrIn0..."
  }
}
```

**Retry with Input Responses:**

```json theme={null}
{
  "jsonrpc": "2.0",
  "id": 3,
  "method": "tools/call",
  "params": {
    "name": "get_weather",
    "arguments": {
      "location": "New York"
    },
    "inputResponses": {
      "github_login": {
        "action": "accept",
        "content": {
          "name": "octocat"
        }
      }
    },
    "requestState": "eyJsb2NhdGlvbiI6Ik5ldyBZb3JrIn0..."
  }
}
```

Note that the JSON-RPC `id` **MUST** be different between the initial request and the retry.

### List Changed Notification

When the list of available tools changes, servers that declared the `listChanged`
capability **SHOULD** send a notification to clients that have opened a
[`subscriptions/listen`](/specification/2026-07-28/basic/patterns/subscriptions) stream with
`toolsListChanged: true`:

```json theme={null}
{
  "jsonrpc": "2.0",
  "method": "notifications/tools/list_changed",
  "params": {
    "_meta": {
      "io.modelcontextprotocol/subscriptionId": "listen-1"
    }
  }
}
```

## Message Flow

```mermaid theme={null}
sequenceDiagram
    participant LLM
    participant Client
    participant Server

    Note over Client,Server: Discovery
    Client->>Server: tools/list
    Server-->>Client: List of tools

    Note over Client,LLM: Tool Selection
    LLM->>Client: Select tool to use

    Note over Client,Server: Invocation
    Client->>Server: tools/call
    Server-->>Client: Tool result
    Client->>LLM: Process result

    opt listChanged
      Client->>Server: subscriptions/listen (toolsListChanged: true)
      Server--)Client: notifications/subscriptions/acknowledged
      Note over Client,Server: Updates
      Server--)Client: notifications/tools/list_changed
      Client->>Server: tools/list
      Server-->>Client: Updated tools
    end
```

## Data Types

### Tool

A tool definition includes:

* `name`: Unique identifier for the tool
* `title`: Optional human-readable name of the tool for display purposes.
* `description`: Optional human-readable description of functionality
* `icons`: Optional array of icons for display in user interfaces
* `inputSchema`: JSON Schema defining expected parameters
  * Follows the [JSON Schema usage guidelines](/specification/2026-07-28/basic#json-schema-usage)
  * Defaults to 2020-12 if no `$schema` field is present
  * **MUST** be a valid JSON Schema object (not `null`)
  * For tools with no parameters, use one of these valid approaches:
    * `{ "type": "object", "additionalProperties": false }` - **Recommended**: explicitly accepts only empty objects
    * `{ "type": "object" }` - accepts any object (including with properties)
  * Properties **MAY** include an [`x-mcp-header`](#x-mcp-header) annotation to expose
    parameter values as HTTP headers
* `outputSchema`: Optional JSON Schema defining expected output structure
  * Follows the [JSON Schema usage guidelines](/specification/2026-07-28/basic#json-schema-usage)
  * Defaults to 2020-12 if no `$schema` field is present
* `annotations`: Optional properties describing tool behavior

> [!WARNING]
>
> For trust & safety and security, clients **MUST** consider tool annotations to
> be untrusted unless they come from trusted servers.

#### Tool Names

* Tool names **SHOULD** be between 1 and 128 characters in length (inclusive).
* Tool names **SHOULD** be considered case-sensitive.
* The following **SHOULD** be the only allowed characters: uppercase and lowercase ASCII letters (A-Z, a-z), digits
  (0-9), underscore (\_), hyphen (-), and dot (.)
* Tool names **SHOULD NOT** contain spaces, commas, or other special characters.
* Tool names **SHOULD** be unique within a server.
* Example valid tool names:
  * `getUser`
  * `DATA_EXPORT_v2`
  * `admin.tools.list`

> [!NOTE]
>
> Tool name uniqueness is scoped to a single server. Clients or proxies that
> aggregate tools from multiple servers **MAY** encounter naming collisions (for
> example, two servers each exposing a `search` tool) and **SHOULD** implement a
> disambiguation strategy such as prefixing tool names with a server identifier.
>
> The server `name` (from `serverInfo`) is not guaranteed to be unique across
> servers and **SHOULD NOT** be relied upon for disambiguation.

#### x-mcp-header

The `x-mcp-header` extension property allows servers to designate specific tool
parameters to be mirrored into HTTP headers when using the
[Streamable HTTP transport](/specification/2026-07-28/basic/transports/streamable-http#custom-headers-from-tool-parameters).
This enables network intermediaries (load balancers, proxies, WAFs) to route and process
requests based on parameter values without parsing the request body.

The `x-mcp-header` property is placed directly within the JSON Schema of the property to
be mirrored. Its value specifies the name portion of the resulting `Mcp-Param-{name}`
HTTP header.

**Constraints on `x-mcp-header` values:**

* **MUST NOT** be empty
* **MUST** match HTTP field-name token syntax (`1*tchar`, [RFC 9110 Section 5.1](https://datatracker.ietf.org/doc/html/rfc9110#section-5.1))
* **MUST NOT** contain control characters, including carriage return (CR, `\r`) or
  line feed (LF, `\n`)
* **MUST** be case-insensitively unique among all `x-mcp-header` values in the
  `inputSchema`
* **MUST** only be applied to parameters with primitive types (integer, string, boolean).
  Parameters with type `number` are not permitted. Integer values **MUST** be within the
  safe range for integers represented using IEEE754 double-precision floating point numbers (−2<sup>53</sup>+1 to 2<sup>53</sup>−1)
* **MUST** only be applied to properties that are *statically reachable* from the schema
  root, as defined in
  [Custom Headers from Tool Parameters](/specification/2026-07-28/basic/transports/streamable-http#custom-headers-from-tool-parameters),
  which also defines how header values are extracted from call arguments

Clients using the Streamable HTTP transport **MUST** reject tool definitions where any
`x-mcp-header` value violates these constraints. Rejection means the client **MUST**
exclude the invalid tool from the result of `tools/list`. Clients **SHOULD** log a
warning when rejecting a tool definition, including the tool name and the reason for
rejection. This ensures that a single malformed tool definition does not prevent other
valid tools from being used. Clients using other transports (e.g., stdio) **MAY** ignore
`x-mcp-header` annotations entirely.

**Example tool definition with `x-mcp-header`:**

```json theme={null}
{
  "name": "execute_sql",
  "description": "Execute SQL on Google Cloud Spanner",
  "inputSchema": {
    "type": "object",
    "properties": {
      "region": {
        "type": "string",
        "description": "The region to execute the query in",
        "x-mcp-header": "Region"
      },
      "query": {
        "type": "string",
        "description": "The SQL query to execute"
      }
    },
    "required": ["region", "query"]
  }
}
```

In this example, when the tool is called with `"region": "us-west1"`, the client adds
the header `Mcp-Param-Region: us-west1` to the HTTP request.

> [!WARNING]
>
> Server developers **SHOULD NOT** mark sensitive parameters (passwords, API keys, tokens,
> PII) with `x-mcp-header`, as header values are visible to network intermediaries.

### Tool Result

Tool results may contain [**structured**](#structured-content) or **unstructured** content.

**Unstructured** content is returned in the `content` field of a result, and can contain multiple content items of different types:

> [!NOTE]
>
> All content types (text, image, audio, resource links, and embedded resources)
> support optional
> [annotations](/specification/2026-07-28/server/resources#annotations) that
> provide metadata about audience, priority, and modification times. This is the
> same annotation format used by resources and prompts.

#### Text Content

```json theme={null}
{
  "type": "text",
  "text": "Tool result text"
}
```

#### Image Content

```json theme={null}
{
  "type": "image",
  "data": "base64-encoded-data",
  "mimeType": "image/png",
  "annotations": {
    "audience": ["user"],
    "priority": 0.9
  }
}
```

#### Audio Content

```json theme={null}
{
  "type": "audio",
  "data": "base64-encoded-audio-data",
  "mimeType": "audio/wav"
}
```

#### Resource Links

A tool **MAY** return links to [Resources](/specification/2026-07-28/server/resources), to provide additional context
or data. In this case, the tool will return a URI that can be subscribed to or fetched by the client:

```json theme={null}
{
  "type": "resource_link",
  "uri": "file:///project/src/main.rs",
  "name": "main.rs",
  "description": "Primary application entry point",
  "mimeType": "text/x-rust"
}
```

Resource links support the same [Resource annotations](/specification/2026-07-28/server/resources#annotations) as regular resources to help clients understand how to use them.

> [!NOTE]
>
> Resource links returned by tools are not guaranteed to appear in the results
> of a `resources/list` request.

#### Embedded Resources

[Resources](/specification/2026-07-28/server/resources) **MAY** be embedded to provide additional context
or data using a suitable [URI scheme](./resources#common-uri-schemes). Servers that use embedded resources **SHOULD** implement the `resources` capability:

```json theme={null}
{
  "type": "resource",
  "resource": {
    "uri": "file:///project/src/main.rs",
    "mimeType": "text/x-rust",
    "text": "fn main() {\n    println!(\"Hello world!\");\n}"
  },
  "annotations": {
    "audience": ["user", "assistant"],
    "priority": 0.7,
    "lastModified": "2025-05-03T14:30:00Z"
  }
}
```

Embedded resources support the same [Resource annotations](/specification/2026-07-28/server/resources#annotations) as regular resources to help clients understand how to use them.

#### Structured Content

**Structured** content is returned as a JSON value in the `structuredContent` field of a result. This can be any JSON value (object, array, string, number, boolean, or null) that conforms to the tool's `outputSchema` if one is defined.

For backwards compatibility, a tool that returns structured content SHOULD also return the serialized JSON in a TextContent block.

> [!NOTE]
>
> `structuredContent` is server-produced result data and is unrelated to LLM
> "structured outputs" (schema-constrained model generation).

#### Output Schema

Tools may also provide an output schema for validation of structured results.
If an output schema is provided:

* Servers **MUST** provide structured results that conform to this schema.
* Clients **SHOULD** validate structured results against this schema.

Example tool with output schema:

```json theme={null}
{
  "name": "get_weather_data",
  "title": "Weather Data Retriever",
  "description": "Get current weather data for a location",
  "inputSchema": {
    "type": "object",
    "properties": {
      "location": {
        "type": "string",
        "description": "City name or zip code"
      }
    },
    "required": ["location"]
  },
  "outputSchema": {
    "type": "object",
    "properties": {
      "temperature": {
        "type": "number",
        "description": "Temperature in celsius"
      },
      "conditions": {
        "type": "string",
        "description": "Weather conditions description"
      },
      "humidity": {
        "type": "number",
        "description": "Humidity percentage"
      }
    },
    "required": ["temperature", "conditions", "humidity"]
  }
}
```

Example valid response for this tool:

```json theme={null}
{
  "jsonrpc": "2.0",
  "id": 5,
  "result": {
    "resultType": "complete",
    "content": [
      {
        "type": "text",
        "text": "{\"temperature\": 22.5, \"conditions\": \"Partly cloudy\", \"humidity\": 65}"
      }
    ],
    "structuredContent": {
      "temperature": 22.5,
      "conditions": "Partly cloudy",
      "humidity": 65
    }
  }
}
```

Example tool with array output schema:

```json theme={null}
{
  "name": "list_users",
  "title": "User List",
  "description": "Returns a list of all users",
  "inputSchema": {
    "type": "object",
    "properties": {}
  },
  "outputSchema": {
    "type": "array",
    "items": {
      "type": "object",
      "properties": {
        "id": { "type": "string" },
        "name": { "type": "string" },
        "email": { "type": "string" }
      },
      "required": ["id", "name", "email"]
    }
  }
}
```

Example valid response for a tool with array output:

```json theme={null}
{
  "jsonrpc": "2.0",
  "id": 6,
  "result": {
    "resultType": "complete",
    "content": [
      {
        "type": "text",
        "text": "Found 2 users: Alice (alice@example.com) and Bob (bob@example.com)."
      }
    ],
    "structuredContent": [
      { "id": "1", "name": "Alice", "email": "alice@example.com" },
      { "id": "2", "name": "Bob", "email": "bob@example.com" }
    ]
  }
}
```

Providing an output schema helps clients and LLMs understand and properly handle structured tool outputs by:

* Enabling strict schema validation of responses
* Providing type information for better integration with programming languages
* Guiding clients and LLMs to properly parse and utilize the returned data
* Supporting better documentation and developer experience

### Schema Examples

#### Tool with default 2020-12 schema:

```json theme={null}
{
  "name": "calculate_sum",
  "description": "Add two numbers",
  "inputSchema": {
    "type": "object",
    "properties": {
      "a": { "type": "number" },
      "b": { "type": "number" }
    },
    "required": ["a", "b"]
  }
}
```

#### Tool with explicit draft-07 schema:

```json theme={null}
{
  "name": "calculate_sum",
  "description": "Add two numbers",
  "inputSchema": {
    "$schema": "http://json-schema.org/draft-07/schema#",
    "type": "object",
    "properties": {
      "a": { "type": "number" },
      "b": { "type": "number" }
    },
    "required": ["a", "b"]
  }
}
```

#### Tool with no parameters:

```json theme={null}
{
  "name": "get_current_time",
  "description": "Returns the current server time",
  "inputSchema": {
    "type": "object",
    "additionalProperties": false
  }
}
```

## Stateful Tools

> [!NOTE]
>
> This section is non-normative guidance for tool design. The protocol has no
> concept of a state handle; from the wire's perspective a handle is an ordinary
> string in a tool result and an ordinary argument to subsequent tool calls.

MCP has no protocol-level session, so a server cannot rely on implicit
per-connection state to relate one tool call to the next. Servers that need to
maintain state across calls — a shopping cart, an open browser context, a
database transaction — should do so by returning an explicit handle from a
creation tool and accepting that handle as an argument on subsequent calls.

For example, a server that manages a shopping cart might expose:

```jsonc theme={null}
// → tools/call
{ "name": "create_basket", "arguments": {} }

// ← result
{
  "content": [{ "type": "text", "text": "Created basket bsk_a1b2c3" }],
  "structuredContent": { "basket_id": "bsk_a1b2c3" }
}

// → tools/call
{
  "name": "add_item",
  "arguments": { "basket_id": "bsk_a1b2c3", "sku": "..." }
}
```

The model is responsible for carrying `basket_id` forward; the server stores
the cart contents under that key and looks them up on each call.

When designing handles, servers should consider:

* **Authorization.** For authenticated servers, a handle is a name, not a
  capability. The server should validate the caller's authorization against the
  handle on every call. For unauthenticated servers, where the handle is
  necessarily a bearer token, it should be generated with sufficient entropy
  (e.g., a UUIDv4) and given a bounded lifetime.
* **Opacity.** Handles that encode internal structure invite parsing or
  guessing; opaque identifiers do not.
* **Lifetime.** Because handles outlive any single connection, the server's
  retention policy should be stated in the creation tool's description (e.g.,
  "baskets expire after 24 hours of inactivity") so the model can see it when
  deciding to create state.
* **Expiry errors.** A call against an expired or unknown handle should return
  a tool execution error that says so, so the model can recover by creating a
  new one.

## Error Handling

Tools use two error reporting mechanisms:

1. **Protocol Errors** indicate issues with the request structure itself that models are less likely to be able to fix:

   * Unknown tool
   * Malformed requests (requests that fail to satisfy [CallToolRequest schema](/specification/2026-07-28/schema#calltoolrequest))
   * Server errors

   They are returned as standard JSON-RPC errors:

   ```json theme={null}
   {
     "jsonrpc": "2.0",
     "id": 3,
     "error": {
       "code": -32602,
       "message": "Unknown tool: invalid_tool_name"
     }
   }
   ```

2. **Tool Execution Errors** contain actionable feedback that language models can use to self-correct and retry with adjusted parameters:

   * API failures
   * Input validation errors (e.g., date in wrong format, value out of range)
   * Business logic errors

   They are reported in tool results with `isError: true`:

   ```json theme={null}
   {
     "jsonrpc": "2.0",
     "id": 4,
     "result": {
       "resultType": "complete",
       "content": [
         {
           "type": "text",
           "text": "Invalid departure date: must be in the future. Current date is 08/08/2025."
         }
       ],
       "isError": true
     }
   }
   ```

Clients **MAY** provide protocol errors to language models, though these are less likely to result in successful recovery.
Clients **SHOULD** provide tool execution errors to language models to enable self-correction.

## Security Considerations

1. Servers **MUST**:
   * Validate all tool inputs
   * Implement proper access controls
   * Rate limit tool invocations
   * Sanitize tool outputs

2. Clients **SHOULD**:
   * Prompt for user confirmation on sensitive operations
   * Show tool inputs to the user before calling the server, to avoid malicious or
     accidental data exfiltration
   * Validate tool results before passing to LLM
   * Follow the [`$ref` resolution requirements](/specification/2026-07-28/basic/index#\$ref-resolution)
     when validating tool inputs and outputs against `inputSchema` and `outputSchema`
   * Implement timeouts for tool calls
   * Log tool usage for audit purposes